# Set up the Microsoft 365 connector
Source: https://claude.com/docs/government/connectors/microsoft-365

Register a Microsoft Entra application for the Microsoft 365 connector in Claude Desktop, choose its read and write permissions, and fix sign-in errors.

> **Who this is for:** Organization owners and tenant administrators who want Claude to reach their agency's Microsoft 365 content, and who can register an application in Microsoft Entra ID (or can work with someone who can).

The Microsoft 365 connector lets Claude Desktop read and search your agency's Outlook mail, calendar, and OneDrive and SharePoint files, and read Teams chats. With the [write permissions](#write-access) you choose, it can also send mail, change calendar events, create or replace files, and post in Teams. The connector runs locally on each member's machine: when a member signs in with their own Microsoft account, Claude Desktop calls Microsoft Graph directly from their device, so those calls and the member's sign-in tokens stay between their device and Microsoft and never pass through any Anthropic service. What Claude reads into a conversation is then handled like anything else the member sends to Claude.

Because each member signs in individually, Claude can only reach content that the signed-in member can already open in Microsoft 365. Your existing Microsoft 365 permissions, sharing rules, and Conditional Access policies apply unchanged.

First, someone with administrator access in Microsoft Entra ID registers an application in your Microsoft tenant. Then you enter that application's details on the **Microsoft 365** card on the [Config](/docs/government/org-admin/configuration) page. Claude for Microsoft 365, the add-in for Excel, Word, and PowerPoint, is a separate product with [its own setup](/docs/government/deploy-microsoft-365/configure).

## Before you start

You need someone with the **Cloud Application Administrator**, **Application Administrator**, or **Global Administrator** role in your Microsoft Entra tenant. That person registers the application and approves the Microsoft Graph permissions for your whole tenant. If that isn't you, send them the [Register an application in Microsoft Entra](#register-an-application-in-microsoft-entra) section below and the permissions you plan to select under [**Access**](#choose-which-microsoft-365-permissions-to-allow); you can fill in the Config page form once they send you the two IDs and tell you which Microsoft cloud the tenant is in.

## Register an application in Microsoft Entra

For the portal screens in more detail, see the first step of [Set up the local connector](/docs/third-party/claude-desktop/connectors-m365-local#set-up-the-local-connector) in the Claude Desktop documentation.

Microsoft 365 GCC (the standard Government Community Cloud) uses the commercial Microsoft Entra service, so follow the steps below unchanged and leave **Azure cloud** set to **Commercial** when you [configure the connector on the Config page](#configure-the-connector-on-the-config-page).

GCC High and DoD tenants use the Azure Government cloud instead. Register the application at `https://entra.microsoft.us` (or `https://portal.azure.us`) rather than `entra.microsoft.com`, and select the matching **Azure cloud** value when you [configure the connector on the Config page](#configure-the-connector-on-the-config-page).

**1. Create the app registration**

1. In the [Microsoft Entra admin center](https://entra.microsoft.com), open **App registrations** from the left navigation and select **+ New registration**.
2. Under **Supported account types**, choose **Single tenant only - \{your organization}**. Older versions of the portal label this option **Accounts in this organizational directory only (Single tenant)**.
3. Leave **Redirect URI** blank for now, and select **Register**.

**2. Add the redirect URIs**

On the **Authentication** page, add these three redirect URIs under **Mobile and desktop applications** (the Windows, UWP, and Console card, not the iOS/macOS card). Replace `APPLICATION_CLIENT_ID` with the **Application (client) ID** shown on the application's Overview page.

```text theme={null}
http://localhost
ms-appx-web://Microsoft.AAD.BrokerPlugin/APPLICATION_CLIENT_ID
msauth.com.anthropic.claudefordesktop://auth
```

The `http://localhost` URI is the standard loopback redirect for browser sign-in. When a member signs in through their browser, Microsoft Entra sends the response to a temporary listener on the member's own machine, so it never leaves the device. The other two URIs let Claude Desktop sign in through the operating system's account broker on Windows and macOS devices that meet the [brokered sign-in requirements](#brokered-sign-in-requirements). Brokered sign-in carries the device-identity claim that Conditional Access policies such as **Require compliant device** evaluate, so register all three now even if you are not sure you need them.

> [!NOTE]
>
> All three URIs must be under **Mobile and desktop applications**, not **Web**. After you save, Entra may display the `msauth.com.anthropic.claudefordesktop://auth` URI under a separate **iOS/macOS** section. That's expected, since both sections are public-client platforms. To double-check, open **Manage > Manifest** and confirm the three URIs appear under `publicClient.redirectUris` rather than `web.redirectUris`. If the list also contains `msauth.com.anthropic.claudefordesktop.helper://auth`, remove that entry. Claude Desktop does not use it.

**3. Allow public client flows**

Still under **Authentication**, set **Allow public client flows** to **Yes**, and select **Save**. Claude Desktop signs in as a public client with no client secret, and with this setting off, brokered sign-in on managed devices fails with Entra error `AADSTS7000218`.

> [!WARNING]
>
> Setting **Allow public client flows** to **Yes** also permits the device-code sign-in flow, which attackers can abuse for phishing. A Conditional Access policy scoped to **All resources** can block that flow. A policy scoped to this app registration can't, because Conditional Access evaluates the resource a token is requested for rather than the requesting client. The connector works whether or not you block the flow.

**4. Add and approve Microsoft Graph permissions**

Under **API permissions**, add these **Microsoft Graph** **Delegated permissions**, then select **Grant admin consent for \{your tenant name}** and confirm.

* `User.Read` (under **User**) and `offline_access` (under **OpenId permissions**). The connector always requests these two at sign-in, so they must be approved regardless of what you select under **Access** later.
* Every permission you plan to select under **Access** on the Config page. The eight Default permissions (`Mail.Read`, `Mail.Read.Shared`, `Calendars.Read`, `Calendars.Read.Shared`, `Files.Read.All`, `Sites.Read.All`, `Chat.Read`, `OnlineMeetings.Read`) are pre-selected there. See [Choose which Microsoft 365 permissions to allow](#choose-which-microsoft-365-permissions-to-allow) for what each one does.

The **Grant admin consent** step approves these permissions once for every member of your Microsoft tenant, so individual members are not asked to approve them again when they sign in. Until you complete this step, members see Entra error `AADSTS65001` at sign-in (or, on tenants that allow members to approve permissions themselves, a per-member consent prompt).

> [!NOTE]
>
> A delegated permission lets the application act on a member's behalf, limited to whatever that member can already do. It does not let Claude see content the member cannot see. For example, granting `Files.Read.All` lets Claude read files the signed-in member can open, not every file in your tenant.

**5. Copy the two IDs**

On the application's **Overview** page, copy the **Application (client) ID** and the **Directory (tenant) ID**.

### Allow outbound network access

The connector calls Microsoft directly from each member's device, so devices need outbound HTTPS access to the Microsoft Entra and Microsoft Graph hosts for your cloud.

| Azure cloud | Sign-in host | Microsoft Graph host |
| - | - | - |
| Commercial and GCC | `login.microsoftonline.com` | `graph.microsoft.com` |
| US Government GCC-High | `login.microsoftonline.us` | `graph.microsoft.us` |
| US Government DoD | `login.microsoftonline.us` | `dod-graph.microsoft.us` |

Downloads of OneDrive and SharePoint files also need access to your Microsoft tenant's SharePoint and OneDrive hosts. For Office documents, such as Word and PowerPoint files, also allow `*.svc.ms`, which Microsoft lists with its SharePoint and OneDrive endpoints for each of these clouds. See the network hosts step of [Set up the local connector](/docs/third-party/claude-desktop/connectors-m365-local#set-up-the-local-connector) in the Claude Desktop documentation.

No outbound access to any Anthropic host is needed for the connector's Microsoft 365 calls.

## Configure the connector on the Config page

On the [Config](/docs/government/org-admin/configuration) page, select the **Integrations** category, expand the **Microsoft 365** card, and fill in the form.

| Field | What to enter |
| - | - |
| **Tenant ID** | The **Directory (tenant) ID** from the application's Overview page. |
| **Client ID** | The **Application (client) ID** from the application's Overview page. |
| **Azure cloud** | **Commercial** for most tenants, including Microsoft 365 GCC. Choose **US Government GCC-High** or **US Government DoD** only if your Microsoft tenant is in one of those clouds. |
| **Access** | See [Choose which Microsoft 365 permissions to allow](#choose-which-microsoft-365-permissions-to-allow). |
| **Optional tools** | Select **SharePoint lists and page publishing** or **Sharing links** to give Claude those tools. Both are off by default and need Claude Desktop 19.9903.0 or later. The tools that make changes also need a [write permission](#write-access). |

Save the card. The connector reaches each member's Claude Desktop the next time it starts or the member signs in to Claude for Government. To turn the connector off, clear both **Tenant ID** and **Client ID** and save the card at each level where it is set. Members who already have Claude Desktop open keep the connector until [the app relaunches](/docs/government/config/overview#when-changes-take-effect).

## Choose which Microsoft 365 permissions to allow

The **Access** picker controls which Microsoft Graph delegated permissions Claude Desktop requests when a member signs in. The permissions marked **Default** below are already selected when you first open the card and give read-only access to the member's mail, calendar, files, sites, Teams chat, and online meetings. At least one permission must be selected.

Whatever you select here must also be added and approved on the Entra app registration (step 4 above).

* **Writing**: Claude Desktop offers a write action only when you select its permission here. To give groups different write permissions, set the card at the group scope on the Config page; see [Group-specific settings](/docs/government/config/overview#group-specific-settings).
* **Reading**: Microsoft Entra [grants every permission approved for the application](/docs/third-party/claude-desktop/connectors-m365-local-permissions#configure-scopes), requested or not, so clearing a **Default** permission here doesn't stop Claude from reading that content. [Revoke every permission that reads it](#revoke-a-permission), including a `ReadWrite` one such as `Mail.ReadWrite`, or [give a group less read access](#give-a-group-less-read-access).

### Read access

| Permission | What it lets Claude do |
| - | - |
| `Mail.Read` (Default) | Read the member's mail |
| `Mail.Read.Shared` (Default) | Read the member's mail and mail in mailboxes shared with the member |
| `Calendars.Read` (Default) | Read the member's calendar events |
| `Calendars.Read.Shared` (Default) | Read events on the member's calendars and shared calendars, and find free meeting times |
| `Files.Read.All` (Default) | Read files the member can open in OneDrive and SharePoint |
| `Sites.Read.All` (Default) | Read SharePoint site content and files the member can open |
| `Chat.Read` (Default) | Read the member's Teams chats |
| `OnlineMeetings.Read` (Default) | Read the member's online meetings |
| `MailboxSettings.Read` | Read the member's mailbox time zone so that dates in requests follow the member's local time rather than UTC |
| `People.Read` | Search for people by name or email address and, on Claude Desktop 19.9903.0 or later, see their contact details |
| `Team.ReadBasic.All` | List the member's teams in Microsoft Teams |
| `Channel.ReadBasic.All` | List the channels in the member's teams |

### Read access requiring administrator approval

These two permissions always require the **Grant admin consent** step in Entra, regardless of your tenant's user-consent policy. Until that step is done, sign-in fails for every member when either permission is requested.

| Permission | What it lets Claude do |
| - | - |
| `ChannelMessage.Read.All` | Search messages in the member's Teams chats and channels and, on Claude Desktop 1.49585.0 or later, read channel messages. Without it, `Chat.Read` still lets Claude list and read the member's chats. |
| `OnlineMeetingTranscript.Read.All` | Read meeting transcripts |

### Write access

Write permissions let Claude take actions in Microsoft 365 on the member's behalf, such as sending mail, creating calendar events, and replacing files. The connector is read-only unless you select at least one of these. Creating sharing links, publishing pages, and editing SharePoint lists also need the matching choice under [**Optional tools**](#optional-tools).

| Permission | What it lets Claude do |
| - | - |
| `Mail.Send` | Send mail, send drafts, and forward mail on the member's behalf. Forwarding and sending drafts also use a mail read permission (any of `Mail.Read`, `Mail.Read.Shared`, or `Mail.ReadWrite`) for pre-send checks. |
| `Mail.ReadWrite` | Create, edit, and delete drafts; trash, restore, and delete messages; mark messages read or unread; apply and remove categories on messages |
| `Calendars.ReadWrite` | Create, update, delete, and respond to calendar events |
| `Files.ReadWrite.All` | Create, replace, rename, move, copy, and delete files and folders the member can edit in OneDrive and SharePoint; create sharing links for people in your Microsoft tenant; publish pages on SharePoint sites |
| `Sites.ReadWrite.All` | Add, edit, and delete items in SharePoint lists |
| `ChatMessage.Send` | Send messages in the member's existing Teams chats |
| `ChannelMessage.Send` | Post messages to Teams channels |
| `Chat.Create` | Start new Teams chats |
| `MailboxSettings.ReadWrite` | Create and delete the member's mail rules, manage categories, and configure automatic replies |

These permissions apply only to the connector. In Cowork and Code, Claude can save files to a folder on the member's computer, and if OneDrive syncs that folder, those files reach OneDrive. To limit which folders members can pick, use [**Allowed workspace folders**](/docs/government/config/settings#allowed-workspace-folders).

> [!NOTE]
>
> To revoke a permission, clear it under **Access** on every card that uses the application. Then, in the Entra admin center, remove it from the app registration's **API permissions**, and revoke it under **Enterprise applications** > your application > **Permissions**. For a permission on the **User consent** tab, which members approved themselves, follow [Microsoft's steps](https://learn.microsoft.com/en-us/entra/identity/enterprise-apps/manage-application-permissions).
>
> Claude can keep using a revoked permission until the member's current access token expires, up to about 28 hours later. [Revoking the member's sessions](#what-members-see) can stop it sooner.

### Give a group less read access

1. [Register a second application](#register-an-application-in-microsoft-entra), and approve only the permissions that the group should have.
2. On the [group's card](/docs/government/config/overview#group-specific-settings), enter the second application's **Client ID**, under **Access** select only the permissions you approved in step 1, and save.
3. [Look up members of the group](/docs/government/config/overview#comparing-settings-across-levels) to confirm that they get the group's card. Look up anyone who is also in another group, because [a higher-priority group's settings would apply to them instead](/docs/government/config/overview#when-someone-belongs-to-more-than-one-group).
4. Have the group's members restart Claude Desktop and select **Connect** again.

## What members see

After you save the card, **Microsoft 365** appears under **Plugins > Connectors** in each member's Claude Desktop (**Customize > Connectors** on [earlier versions](/docs/government/desktop/plugins#find-and-install-plugins)). The member selects **Connect** and signs in with their Microsoft work account. On devices that meet the brokered sign-in requirements below, this opens the operating system's account picker; otherwise, it opens the default browser.

After signing in, members can use the connector in Chat. It doesn't need Cowork or Advanced file analysis.

Sign-in tokens are stored encrypted on the member's device and persist across restarts, so members are not asked to sign in again each session. Selecting **Disconnect** deletes the connector's stored tokens from the device. On the brokered sign-in path, the device's work or school account is managed by the operating system and remains after Disconnect, and selecting **Connect** again shows the account picker. To end a member's sign-in, revoke the member's sessions in the Entra admin center or, on the brokered sign-in path, remove the account from the device in Windows Settings (**Accounts > Access work or school**) or macOS Company Portal. On Claude Desktop 1.49585.0 or later, revoking sessions takes effect within minutes where Microsoft's [Continuous Access Evaluation](https://learn.microsoft.com/en-us/entra/identity/conditional-access/concept-continuous-access-evaluation) applies. Where it doesn't apply, and on earlier versions, revoking sessions takes effect once the member's current access token expires.

### Brokered sign-in requirements

If your Conditional Access policies require a compliant or managed device, sign-in must carry a device-identity claim. Brokered sign-in provides that claim directly; browser sign-in provides it only when the browser itself is integrated with device identity (for example, Microsoft Edge signed in with the work account on an Entra-joined Windows device, or a macOS browser with the Enterprise SSO integration deployed).

Brokered sign-in requires the broker redirect URIs from step 2, **Allow public client flows** set to **Yes** (step 3), and the following on each device:

| Platform | Broker availability requirements |
| - | - |
| Windows | The device is joined or registered to Entra ID (Entra joined, Entra hybrid joined, or Entra registered). |
| macOS | The Mac is enrolled in device management and registered in Entra ID. **Intune Company Portal** is installed, and an **Extensible SSO** configuration profile of type **Redirect** pointed at the Microsoft Enterprise SSO plug-in is deployed through device management. |

When the broker is unavailable, Claude Desktop falls back to browser sign-in automatically.

## Common problems

| What the member sees | What it means | How to fix it |
| - | - | - |
| **Microsoft 365** is missing from the member's Claude Desktop | The connector is off for the member until a **Microsoft 365** card with a **Tenant ID** and a **Client ID** is in effect for them. | [Fill in the card](#configure-the-connector-on-the-config-page), then restart Claude Desktop. If it is still missing, [look the member up](/docs/government/config/overview#comparing-settings-across-levels) to see which level's card they get. |
| Entra error `AADSTS50011` at sign-in | One of the redirect URIs from step 2 is missing from the app registration, was entered with a different value, or was added under the **Web** platform instead of **Mobile and desktop applications**. The error message names the URI that Claude Desktop sent. | Compare it with step 2 and add or correct that URI under **Mobile and desktop applications**. |
| Entra error `AADSTS900971` at sign-in on macOS | No redirect URI is registered for macOS brokered sign-in. | Add `msauth.com.anthropic.claudefordesktop://auth` under **Mobile and desktop applications** (step 2). |
| Entra error `AADSTS65001` at sign-in, or a Microsoft consent prompt even though you selected **Grant admin consent** | The Microsoft Graph permissions have not been approved for the tenant, or a permission the connector requests is not listed under the app registration's **API permissions** (so **Grant admin consent** never covered it). | Confirm that every permission selected under **Access** on the Config page, plus `User.Read` and `offline_access`, is listed under the app registration's **API permissions**. Add any that are missing, then select **Grant admin consent** (step 4). |
| Entra error `AADSTS7000218` at sign-in | **Allow public client flows** is set to **No** on the app registration. | Set it to **Yes** (step 3). |
| Entra error `AADSTS53000` or `AADSTS53003` when Claude calls Microsoft 365 | A Conditional Access policy requires a compliant or managed device, and either sign-in fell back to the browser because brokered sign-in is not available, or the device does not satisfy the policy's grant control. | Meet the [brokered sign-in requirements](#brokered-sign-in-requirements) for the member's platform, confirm the device satisfies whichever grant control your policy applies (marked compliant, or hybrid joined), and restart Claude Desktop. If the error returns, have the member select **Disconnect**, then **Connect**. |
| Entra error `AADSTS700016` at sign-in | The **Client ID** or **Tenant ID** on the Config page does not match an application in the selected **Azure cloud**. | Re-check the Client ID and Tenant ID against the application's Overview page, and confirm that **Azure cloud** matches the cloud where you registered the application. |
| Sign-in or Claude's Microsoft 365 calls fail with a network error and no `AADSTS` code | The member's device cannot reach the Microsoft Entra or Microsoft Graph host for your Azure cloud. | Allow outbound HTTPS to the hosts listed under [Allow outbound network access](#allow-outbound-network-access). |
| Claude says it can't reach Outlook, OneDrive, SharePoint, or Teams | The member disconnected the connector, or switched it off in an earlier chat. It stays off in new chats until they turn it on. | Have the member go to **Plugins > Connectors** (**Customize > Connectors** on [earlier versions](/docs/government/desktop/plugins#find-and-install-plugins)) and select **Connect** if it shows, then turn on **Microsoft 365** in the **+** menu of a new chat. |
| A tool returns a permission error | The Microsoft Graph permission that tool needs is not approved on the app registration. | Add the permission under the app registration's **API permissions**, select **Grant admin consent** again, and then select the permission under **Access**. |
| Claude gives the wrong number of files in a OneDrive or SharePoint folder | Claude estimated the number or took it from a search, which can include files outside the folder. | Have the member ask Claude to open the folder and list every file as a numbered list, without using search results. |
| Claude finds a OneNote file but cannot open it | Claude cannot open OneNote notebooks or read their pages. | Have the member export the pages from OneNote as a PDF and save the PDF to OneDrive or SharePoint, where Claude can read it. |
| Claude reads a PDF or Office file but can't fill it in or change part of it | The connector gives Claude the file's text, not the file, whichever permissions you select. | Have the member download the file and attach it in Cowork, or in Chat with [**Advanced file analysis**](/docs/government/config/settings#advanced-file-analysis-in-chat) on. |