# Connectors
Source: https://claude.com/docs/government/connectors/overview

Connectors let tenant administrators and organization owners add their agency's MCP servers: who gets them, authentication, OAuth redirect URIs, tool policy.

> **Who this is for:** Tenant administrators and organization owners who want Claude to reach their agency's own systems (for example, an internal search service or a ticketing tool) from Claude Desktop and other Claude products.

Use this page to add Model Context Protocol (MCP) servers for your own systems, choose which Claude products receive each one, and set which of their tools are available to members.

A **connector** is a link between Claude and an external service. The service, your agency's own or a vendor's, runs an MCP server, which is a standard way for a service to publish a set of tools that Claude can call. You add the server once here, and Claude for Government delivers it to the products you select.

> [!NOTE]
>
> These cases are covered on other pages:
>
> * **The Microsoft 365 connector**: see [Set up the Microsoft 365 connector](/docs/government/connectors/microsoft-365)
> * **Plugins**: see [Manage plugins and connectors](/docs/government/config/plugins-and-connectors)

<video aria-label="Video walkthrough: Connectors and plugins" />

Video: Connectors and plugins (1 min 45 s). Narrated with an AI-generated voice, with on-screen captions.

[Transcript](/docs/government/video-walkthroughs#connectors-and-plugins)

## Who receives a connector

To see or add connectors, go to **Settings > Config** and open the **Connectors** card, under **Integrations**. A connector reaches the people whose settings you are editing when you add it: everyone in the [tenant](/docs/government/tenant-admin/configuration), everyone in an [organization](/docs/government/org-admin/configuration), or the members of one directory group, as described under [Group-specific settings](/docs/government/config/overview#group-specific-settings). In every case it is delivered only to the products you select, with the tool policy you set.

A connector added for a group does not always reach every member of the group. Only one group's settings, connectors included, apply to each person, as described under [When someone belongs to more than one group](/docs/government/config/overview#when-someone-belongs-to-more-than-one-group).

When the same connector name is added at more than one level, each member receives only the entry from the [most specific level](/docs/government/config/overview#how-settings-are-applied) that applies to them. That entry replaces the others as a whole, including its address, authentication, products, and tool policy.

### Change or stop an inherited connector

Unless a level above has [locked](/docs/government/config/overview#locks) the **Connectors** card, you can change an inherited connector for the members at your level: click **Add connector** and create one with the same name. The inherited connector's details and stored secret are not copied, so you enter the server address, authentication, and tool policy again. You cannot remove a connector inherited from a level above, but in the same way you can stop it from reaching the members at your level: add one with the same name and select no products under **Apply to**.

## Adding a connector

Go to **Settings > Config**, open the **Connectors** card, and click **Add connector**. On the tenant Config page, you first choose whether organizations **May set their own value** or **Must use this value**, which stops organizations and groups from adding connectors or replacing yours.

### Server address and authentication

* **Name** is a short identifier for the connector. It must be letters a to z in either case, digits, hyphens, or underscores. Claude Desktop shows members [the name](/docs/third-party/claude-desktop/configuration#managedmcpservers) with the capital letters you type. If you add a connector with a name already used at your level, even with different capital letters, the new connector replaces that one, tool policy included.
* **Server URL** is the address of the server's MCP endpoint. It must begin with `https://`. Enter the address the server answers on, not one that redirects to it. Claude Desktop [connects to it directly from each member's device](/docs/government/security/security-and-data-handling#connectors), so the server, and its sign-in provider if it uses OAuth, must be reachable from those devices. You do not need to ask Anthropic to allow either address.
* **Transport** selects how Claude talks to the server. Choose HTTP or SSE to match what your server supports.
* **Authentication** selects how Claude proves who it is to the server:
  * **None** is for a server that needs no sign-in. If the server asks for sign-in anyway, Claude Desktop [lets each member sign in](/docs/third-party/claude-desktop/mcp-sign-in#oauth-sign-in).
  * **Header (shared secret)** sends a fixed header (for example, an authorization token) with every request; the value is stored securely and shown as `••••` after you save, and each member's app receives it.
  * **OAuth (members sign in)** has each member sign in on first use, and their tokens stay on their own machine. Choose it when the server's sign-in provider lets apps register themselves (dynamic client registration).
  * **OAuth (pre-registered app)** also has each member sign in, through an app you register with the server's sign-in provider ahead of time. Choose it when the provider has you create an app and copy its client ID.

Neither OAuth option stores a secret. If the server's sign-in provider requires a client secret, members can't connect to that server.

When you choose either OAuth option, a confirmation checkbox appears on the final step asking you to confirm that the server address is exactly the one you intend, because members are sent to a sign-in page that the server chooses. When sign-in happens somewhere other than the server itself, for example when you set a tenant ID for a Microsoft Entra app, the checkbox names both that sign-in address and the server address.

### Register an app for sign-in

For **OAuth (pre-registered app)**, add Claude Desktop's [redirect URI](/docs/third-party/claude-desktop/mcp-sign-in#oauth-sign-in), `http://127.0.0.1:53280/callback`, to the app's registration with your sign-in provider. If the registration uses another port or `localhost`, set **Callback port** or **Callback host** in the wizard to match. Have the app's client ID ready, and for a single-tenant Microsoft Entra app its tenant ID and scope as well.

For the Claude Code command-line tool, set **Callback port** to the port you registered for Claude Desktop. Also add `http://localhost:PORT/callback`, with that port, to the registration. A connector with a tenant ID is not delivered to the command-line tool.

Enter the scope that your server's own API expects (for example, an `api://` scope for an app registered in your tenant), because Microsoft Graph scopes such as `Mail.Read` would give the connector's server access to members' Microsoft 365 data.

### Tool discovery

The wizard tries to list the tools the server offers, so that you can set policy on them. Discovery runs from your own browser and is best-effort; many servers cannot be reached this way (for example, because they require authentication or are on a private network), and you can always add tools by name on the next step instead.

Discovery can ask you to sign in to the server. The credential is used once in your browser for this probe and is never stored; it is separate from the **Authentication** choice on the Server step, which controls how members authenticate later.

### Products and tool policy

Under **Apply to**, tick the products that should receive this connector. **Microsoft 365** is the [Claude for Microsoft 365 add-in](/docs/government/deploy-microsoft-365/configure#before-you-begin), which cannot receive a connector that uses OAuth or that has any tool switched off.

Under **Tool policy**, switch each of the server's tools on or off, or leave it unlisted. On Claude Desktop, that tool policy shapes what members experience:

* A tool you switch off is blocked, so Claude cannot use it.
* A tool you switch on is available and [needs approval](/docs/third-party/claude-desktop/configuration#tool-permissions-for-managed-mcp-servers) each time Claude uses it, and members are not offered a lasting approval for it. Its permission control is locked, and hovering over it shows **Permission set by your admin**.
* A tool you do not list has no rule from your organization: nothing here blocks it or makes it ask first. When Claude uses it, the member's own choices decide whether Claude asks first, and can include lasting approval. To block a tool, list it and switch it off. To take your rule off a listed tool, remove its row.
* A tool with the **Widget tool** badge is made for the connector's widgets, the interactive pages it shows in Claude Desktop. When you switch one on, Claude Desktop treats it like a tool you do not list.

A widget can use an unlisted tool, or a tool that shows the badge and is switched on, without asking the member. It can't use any other listed tool, so a widget button that needs one fails. To let widgets use that tool, remove its row, which also removes your rule for it.

A saved connector reaches members as described under [When changes take effect](/docs/government/config/overview#when-changes-take-effect).

### Connection to server failed

If **Connect** in Claude Desktop shows "Connection to server failed. You can try again.", check first that the device can reach the server's address, that the app you registered lists the redirect URI, and that no other program is using the callback port. When the provider doesn't list the redirect URI, its own error page opens in the member's browser. In the other two cases the member's [`main.log`](/docs/government/deploy-desktop/configure#troubleshooting) records the reason. [Troubleshoot sign-in](/docs/third-party/claude-desktop/mcp-sign-in#troubleshoot-sign-in) lists other causes.

## Editing and removing a connector

To change a connector, edit it on the **Connectors** card. Changing the authentication method clears any stored secret and the app details saved for **OAuth (pre-registered app)**.

Click the remove button next to a connector to delete it; it is withdrawn from every product [when the change takes effect](/docs/government/config/overview#when-changes-take-effect). If you delete a connector that takes priority over an inherited connector with the same name, the inherited connector applies again.